# gopls-lsp

Go language server for Claude Code, providing code intelligence, refactoring, and analysis.

## Supported Extensions
`.go`

## Installation

Install gopls using the Go toolchain:

```bash
go install golang.org/x/tools/gopls@latest
```

Make sure `$GOPATH/bin` (or `$HOME/go/bin`) is in your PATH.

## More Information
- [gopls Documentation](https://pkg.go.dev/golang.org/x/tools/gopls)
- [GitHub Repository](https://github.com/golang/tools/tree/master/gopls)
